---
title: CLI quickstart
url: https://platform.claude.com/docs/en/cli-sdks-libraries/cli/quickstart
description: Install the ant command-line tool, authenticate, and send your first request to the Claude API.
---

The `ant` CLI provides access to the Claude API from your terminal. Every API resource is exposed as a subcommand, with output formatting, response filtering, and YAML or JSON file input.

<Frame caption="The ant CLI in action.">
  <video aria-label="Screen recording of the ant CLI running in a terminal.">
    <source src="https://platform.claude.com/docs/videos/ant-cli-demo.webm" type="video/webm" />
    <source src="https://platform.claude.com/docs/videos/ant-cli-demo.mp4" type="video/mp4" />
  </video>
</Frame>

Compared to `curl`, `ant` builds request bodies from typed flags or YAML on stdin instead of hand-written JSON. It inlines file contents into string fields with an `@path` reference. It extracts response fields with a built-in `--transform` query, so you don’t need a separate tool such as `jq`. It also paginates list endpoints automatically.

<Info>
  For endpoint-specific parameters and response schemas, see the [API reference](https://platform.claude.com/docs/en/api/cli/messages/create). This page gets you to a working command. For everything else the CLI does, see [Using the CLI](https://platform.claude.com/docs/en/cli-sdks-libraries/cli/using) and [CLI scripting and automation](https://platform.claude.com/docs/en/cli-sdks-libraries/cli/scripting).
</Info>

## Installation

<Tabs noDeepLinks>
  <Tab title="curl (macOS, Linux, WSL)">
    ```bash
    curl -fsSL https://platform.claude.com/install/ant.sh | sh
    ```
  </Tab>

  <Tab title="Homebrew (macOS)">
    ```bash
    brew install anthropics/tap/ant
    ```
  </Tab>

  <Tab title="go install">
    You can also install the CLI from source with `go install`, which requires Go 1.26.11 or later.

    ```bash
    go install github.com/anthropics/anthropic-cli/v2/cmd/ant@latest
    ```

    `go install` places the binary in `$(go env GOPATH)/bin`. Add that directory to your `PATH` if it isn’t already there:

    ```bash
    export PATH="$PATH:$(go env GOPATH)/bin"
    ```
  </Tab>
</Tabs>

On Windows, you can install the CLI inside [Windows Subsystem for Linux (WSL)](https://learn.microsoft.com/windows/wsl/install) with the curl command. If you sign in with the CLI inside WSL, also run your code there so that it finds your sign-in.

Check the installation:

```bash
ant --version
```

To update a curl installation, run the install command again. To install a specific version from the [GitHub releases page](https://github.com/anthropics/anthropic-cli/releases), add the version to the command:

```bash
curl -fsSL https://platform.claude.com/install/ant.sh | sh -s 2.24.0
```

## Authentication

`ant auth login` opens a browser-based OAuth flow against the Claude Console and stores the resulting credentials locally. The CLI then uses them to call the API.

```bash CLI
ant auth login
```

To sign in on a host without a browser or to authenticate another way, see [CLI authentication options](https://platform.claude.com/docs/en/cli-sdks-libraries/cli/authentication). The options include Workload Identity Federation, an API key, and Google Cloud credentials for [Claude Models on Google Cloud (Anthropic managed)](https://platform.claude.com/docs/en/build-with-claude/claude-models-on-google-cloud/anthropic-managed).

## Send your first request

With the binary installed and authenticated, call the [Messages API](https://platform.claude.com/docs/en/api/cli/messages/create):

```bash
ant messages create \
  --model claude-opus-5-6 \
  --max-tokens 1024 \
  --message '{role: user, content: "Hello, Claude"}'
```

```json Output
{
  "model": "claude-opus-5-6",
  "id": "msg_01YMmR5XodC5nTqMxLZMKaq6",
  "type": "message",
  "role": "assistant",
  "content": [
    {
      "type": "text",
      "text": "Hello! How are you doing today? Is there something I can help you with?"
    }
  ],
  "stop_reason": "end_turn",
  "usage": { "input_tokens": 27, "output_tokens": 20 /*, ... */ }
}
```

The response is the full API object.

## Shell completion

The CLI ships completion scripts for bash, zsh, fish, and PowerShell. Generate and install one for your shell:

<Tabs>
  <Tab title="zsh">
    ```bash
    ant @completion zsh > "${fpath[1]}/_ant"
    # Restart your shell or run: autoload -U compinit && compinit
    ```
  </Tab>

  <Tab title="bash">
    ```bash
    ant @completion bash > /etc/bash_completion.d/ant
    ```
  </Tab>

  <Tab title="fish">
    ```bash
    ant @completion fish > ~/.config/fish/completions/ant.fish
    ```
  </Tab>

  <Tab title="PowerShell">
    ```powershell
    ant '@completion' pwsh | Out-String | Invoke-Expression
    # To persist across sessions:
    # ant '@completion' pwsh >> $PROFILE
    ```
  </Tab>
</Tabs>

## Next steps

<CardGroup cols={3}>
  <Card title="CLI authentication options" icon="lock" href="https://platform.claude.com/docs/en/cli-sdks-libraries/cli/authentication">
    API keys, headless hosts, multiple workspaces, and named profiles
  </Card>

  <Card title="Using the CLI" icon="terminal" href="https://platform.claude.com/docs/en/cli-sdks-libraries/cli/using">
    Command structure, output formats, GJSON transforms, and request bodies
  </Card>

  <Card title="CLI scripting and automation" icon="code" href="https://platform.claude.com/docs/en/cli-sdks-libraries/cli/scripting">
    Version control for API resources, scripting patterns, and use from Claude Code
  </Card>
</CardGroup>