---
title: CLI authentication options
url: https://platform.claude.com/docs/en/cli-sdks-libraries/cli/authentication
description: Authenticate the ant CLI with interactive sign-in, API keys, named profiles, and Workload Identity Federation.
---

The `ant` CLI supports several credential sources. The [CLI quickstart](https://platform.claude.com/docs/en/cli-sdks-libraries/cli/quickstart#authentication) covers the one-command sign-in (`ant auth login`). This page covers every option in full.

## Interactive sign-in

To call the API from your own machine, sign in with `ant auth login`. It opens a browser-based OAuth flow against the Claude Console. The CLI stores the resulting credentials under `$ANTHROPIC_CONFIG_DIR` (see [Configuration directory](https://platform.claude.com/docs/en/manage-claude/wif-reference#configuration-directory) for the OS-specific default). On a remote host or in any environment without a local browser, pass `--no-browser` to print the authorize URL. Then, paste the returned code back into the terminal.

```bash CLI
ant auth login

# On a remote host without a browser:
ant auth login --no-browser

# Select a specific workspace and skip the browser picker:
ant auth login --workspace-id wrkspc_01...

# If the profile that you name with --profile doesn't exist,
# the sign-in creates it.
ant auth login --profile work
```

The CLI stores each sign-in under a profile. The first time you sign in under a profile, you select a [workspace](https://platform.claude.com/docs/en/manage-claude/workspaces) in the browser. If you belong to more than one Claude Console organization, you select the organization first. The issued token is [scoped to that workspace](https://platform.claude.com/docs/en/manage-claude/workspaces#api-keys-and-resource-scoping), so the CLI can only see resources that belong to it. Pass `--workspace-id` to select a workspace directly and skip the workspace picker.

The profile keeps that organization and workspace for its later sign-ins. To work in another organization or workspace, sign in under a new profile (see [Switch between workspaces](https://platform.claude.com/docs/en/cli-sdks-libraries/cli/authentication#switch-between-workspaces)). You can also change the profile’s organization or workspace and sign in again (see [Manage profiles](https://platform.claude.com/docs/en/cli-sdks-libraries/cli/authentication#manage-profiles)).

Interactive sign-in is intended for local development and scripting on your own machine. For non-interactive workloads such as CI, servers, and containers, use [Workload Identity Federation](https://platform.claude.com/docs/en/manage-claude/workload-identity-federation) instead.

Signing in writes credentials to `credentials/<profile>.json`. The first sign-in for a profile also creates `configs/<profile>.json`.

A sign-in that names a profile, with `--profile` or `ANTHROPIC_PROFILE`, makes that profile the [active profile](https://platform.claude.com/docs/en/manage-claude/wif-reference#active-profile). Any command that doesn’t name a profile, a sign-in included, uses the active profile. Until you make another profile active, that’s `default`.

To remove the active profile’s stored credentials, run `ant auth logout`. The profile keeps its organization and workspace. To clear every profile, those settings included, run `ant auth logout --all`.

## Admin access

To manage your organization, such as with the organization commands for the [Admin API](https://platform.claude.com/docs/en/manage-claude/admin-api), you need the latest version of `ant`. To install `ant`, see [Installation](https://platform.claude.com/docs/en/cli-sdks-libraries/cli/quickstart#installation) in the CLI quickstart. To sign in with the `org:admin` scope, you need the admin role (see the Admin API page’s [Organization roles and permissions](https://platform.claude.com/docs/en/manage-claude/admin-api#organization-roles-and-permissions) section).

Unlike a usual sign-in, which works in one workspace, an admin sign-in can make changes across your organization.

The following commands change environment variables, so run them in a shell that you keep for administration. They list your profiles, unset `ANTHROPIC_API_KEY`, sign in under a separate profile with the `org:admin` scope, and export the token. The `--admin` flag in the `ant auth login` command adds the `org:admin` scope to the scopes that a sign-in already requests.

The sign-in also makes the `admin` profile the CLI’s active profile. Your other shells use it too. Until you switch back, clients in those shells that use the active profile, such as the `ant` CLI, can run as an admin.

```bash CLI
# List your profiles. An asterisk marks the active one.
# Note it, so that you can switch back later:
ant profile list

# Unset the API key variable.
# While that variable is set, the SDK and the CLI use the key and not the token:
unset ANTHROPIC_API_KEY

ant auth login --profile admin --admin
export ANTHROPIC_AUTH_TOKEN=$(ant auth print-credentials \
  --profile admin --access-token)
```

In this shell, the SDK and the `ant` CLI send the exported token on every call, whichever profile is active.

If the sign-in fails with `This organization doesn't allow signing in without an API key`, rerun the commands with `--scope "org:admin"` in place of `--admin`. The resulting token can manage your organization but can’t call Claude.

For organization webhooks, sign in another way, as the [Sign in for organization webhooks](https://platform.claude.com/docs/en/manage-claude/admin-api-keys#sign-in-for-organization-webhooks) section describes.

In this shell, run organization commands. For example, `ant organization:users list` lists your organization’s members.

The token in `ANTHROPIC_AUTH_TOKEN` is short-lived, and nothing renews it there. When requests start to return 401, follow these steps:

1. Rerun the `export` command, which gets a new token if the old one has expired.
2. If requests still return 401, sign in again with the same `ant auth login` command that you used, and rerun the `export` command.

When you finish your admin work, undo what the sign-in commands changed. What to run for the active profile depends on whether you have a profile other than the one you signed in under:

* **You have another profile:** Switch back to the profile that was active before you signed in. If it was `default`, run `ant profile activate default`.
* **You have no other profile:** `ant auth logout --all` revokes the tokens on the server and removes every profile and credential. Run it so that the profile you signed in under doesn’t stay the active one.

If you switched back, the profile you signed in under keeps its credential on disk. If you won’t need that credential for your next admin session, run `ant auth logout --profile` with the profile’s name, such as `admin`. That revokes its tokens on the server and deletes the credential.

The `unset` and `export` commands changed environment variables only in the shell where you ran them. To undo them, do one of these:

* Close that shell.
* To keep using the shell, unset `ANTHROPIC_AUTH_TOKEN`, and set `ANTHROPIC_API_KEY` again if you use it.

## API key

The CLI also reads your API key from the `ANTHROPIC_API_KEY` environment variable. Get a key from the [Claude Console](https://platform.claude.com/keys/api-keys).

<Tabs>
  <Tab title="zsh">
    ```bash
    echo 'export ANTHROPIC_API_KEY=sk-ant-api03-...' >> ~/.zshrc
    source ~/.zshrc
    ```
  </Tab>

  <Tab title="bash">
    ```bash
    echo 'export ANTHROPIC_API_KEY=sk-ant-api03-...' >> ~/.bashrc
    source ~/.bashrc
    ```
  </Tab>

  <Tab title="Windows">
    ```powershell
    setx ANTHROPIC_API_KEY "sk-ant-api03-..."
    ```

    Open a new terminal for the change to take effect.
  </Tab>
</Tabs>

To override the key for a single run, pass [`--api-key-stdin`](https://platform.claude.com/docs/en/cli-sdks-libraries/cli/using#global-flags) and pipe the key to the command. To point at a different API host, set `ANTHROPIC_BASE_URL` or pass `--base-url`.

If you use a [personal or service account key](https://platform.claude.com/docs/en/manage-claude/api-keys#key-types) scoped to the organization, [specify the workspace](https://platform.claude.com/docs/en/manage-claude/api-keys#select-a-workspace) to run your command in. Set the `ANTHROPIC_WORKSPACE_ID` environment variable, which the CLI reads automatically, or use the [`--workspace-id` flag](https://platform.claude.com/docs/en/cli-sdks-libraries/cli/using#global-flags). The value must be a `wrkspc_...` ID.

```bash CLI
ant messages create \
  --workspace-id wrkspc_01... \
  --model claude-opus-5-6 \
  --max-tokens 1024 \
  --message '{role: user, content: "Hello, Claude"}'
```

## Claude Models on Google Cloud (Anthropic managed)

To call [Claude Models on Google Cloud (Anthropic managed)](https://platform.claude.com/docs/en/build-with-claude/claude-models-on-google-cloud/anthropic-managed), the CLI uses Google Application Default Credentials instead of `ant auth login` or an API key. To set up the CLI, follow these steps:

1. **Set up the credentials:** See [Authentication on Claude Models on Google Cloud (Anthropic managed)](https://platform.claude.com/docs/en/build-with-claude/claude-models-on-google-cloud/anthropic-managed#authentication).
2. **Set your project ID and workspace ID:** Pass `--google-cloud-project` and `--google-cloud-workspace-id`, or set `ANTHROPIC_GOOGLE_CLOUD_PROJECT` and `ANTHROPIC_GOOGLE_CLOUD_WORKSPACE_ID`. For the other settings and their defaults, see [Project, location, and workspace resolution](https://platform.claude.com/docs/en/build-with-claude/claude-models-on-google-cloud/anthropic-managed#project-location-and-workspace-resolution).
3. **Leave competing settings unset:** An API key, an authentication token, a configuration profile, or Anthropic’s federation variables can take precedence over these settings. Before you run a command, check [which settings to leave unset](https://platform.claude.com/docs/en/build-with-claude/claude-models-on-google-cloud/anthropic-managed#credential-precedence).
4. **Confirm that the CLI uses these settings:** Run `ant auth status` and check that the `Google Cloud` row is marked `(active)`. If you set them with flags, pass the same flags to `ant auth status`.

## Check authentication status

`ant auth status` prints the credential source the CLI selected (API key environment variable, OAuth sign-in, federation, Google Cloud, or profile), the active profile, the workspace the active token is scoped to, and the configuration directory paths. Use it to diagnose why a workload picked the wrong credential or workspace.

```bash CLI
ant auth status
```

```text
Active profile:  default
Config dir:      ~/.config/anthropic
Profile config:  ~/.config/anthropic/configs/default.json
Credentials:     ~/.config/anthropic/credentials/default.json

Credentials
  (active) * Profile (user_oauth) [via active_config]       sk-ant-oat01-EXA...
...

Workspace
  (active) * Workspace                                      wrkspc_01... (Engineering)
```

Read the `(active)` rows to see which credential source and workspace won. The command reports status rather than performing a health check, so don’t script against the exit status. For the full ordering of credential sources, see [Credential precedence](https://platform.claude.com/docs/en/manage-claude/wif-reference#credential-precedence).

## Switch between workspaces

A token from an interactive sign-in is scoped to one workspace at most. To use the CLI against more than one workspace, sign in to each under its own named profile, then switch between them:

```bash CLI
# 1. Create the profile (interactive; pick the other workspace in the
#    browser, or pass --workspace-id to skip the picker):
# ant auth login --profile other-ws

# 2. The sign-in made other-ws active. Switch back to your day-to-day
#    profile, such as default:
ant profile activate default

# 3. Use other-ws for one command; later commands still use default:
ant --profile other-ws models list
ANTHROPIC_PROFILE=other-ws ant models list
```

Run [`ant auth status`](https://platform.claude.com/docs/en/cli-sdks-libraries/cli/authentication#check-authentication-status) to confirm which profile and workspace are active.

<Note>
  An `ANTHROPIC_API_KEY` or `ANTHROPIC_AUTH_TOKEN` in your environment takes precedence over the active profile and over a profile named by `ANTHROPIC_PROFILE` (see [Credential precedence](https://platform.claude.com/docs/en/manage-claude/wif-reference#credential-precedence)). API requests then use that credential, and `ant` prints a note on stderr that says so.
</Note>

With the [latest version of `ant`](https://platform.claude.com/docs/en/cli-sdks-libraries/cli/quickstart#installation), API requests follow these rules unless you pipe a key or token to the command:

* **`--profile` and credentials:** Requests ignore `ANTHROPIC_API_KEY` and `ANTHROPIC_AUTH_TOKEN`, so pass `--profile` to use a profile while either variable is set. They also drop any `Authorization` or `X-Api-Key` line in `ANTHROPIC_CUSTOM_HEADERS`. See [Custom headers](https://platform.claude.com/docs/en/cli-sdks-libraries/cli/using#custom-headers) in Using the CLI.
* **`--profile` and the base URL:** Requests ignore `ANTHROPIC_BASE_URL`. They go to `--base-url` if you pass it. Otherwise, they go to the profile’s `base_url`. If the profile has none, they go to `https://api.anthropic.com`.
* **A signed-out profile:** Requests fail if you pass the profile with `--profile` and it holds no federation settings.
* **A profile that doesn’t exist:** Requests fail if `--profile` names the profile. If `ANTHROPIC_PROFILE` names it, they fail unless `ANTHROPIC_API_KEY` or `ANTHROPIC_AUTH_TOKEN` is set.

## Manage profiles

The `ant profile` subcommands inspect and edit profile state directly:

```bash CLI
ant profile list
ant profile get --profile other-ws
ant profile set workspace_id wrkspc_01... --profile other-ws
```

The writable keys for `ant profile set` are `workspace_id`, `base_url`, `organization_id`, `scope`, `client_id`, and `console_url`. Setting `workspace_id` records the target workspace in the profile config but does not rebind credentials that were already issued; run `ant auth login` again under that profile to mint a token for the new workspace.

For the profile file schema and the federation block, see [Profile configuration file](https://platform.claude.com/docs/en/manage-claude/wif-reference#profile-configuration-file). For Workload Identity Federation, see [Authentication](https://platform.claude.com/docs/en/manage-claude/authentication) and the [WIF reference](https://platform.claude.com/docs/en/manage-claude/wif-reference).

## Next steps

<CardGroup cols={3}>
  <Card title="Using the CLI" icon="terminal" href="https://platform.claude.com/docs/en/cli-sdks-libraries/cli/using">
    Command structure, output formats, GJSON transforms, and request bodies
  </Card>

  <Card title="CLI scripting and automation" icon="code" href="https://platform.claude.com/docs/en/cli-sdks-libraries/cli/scripting">
    Version control for API resources, scripting patterns, and use from Claude Code
  </Card>

  <Card title="Workload Identity Federation" icon="cloud" href="https://platform.claude.com/docs/en/manage-claude/workload-identity-federation">
    Non-interactive authentication for CI, servers, and containers
  </Card>
</CardGroup>