---
title: CLI scripting and automation
url: https://platform.claude.com/docs/en/cli-sdks-libraries/cli/scripting
description: Version-control API resources as files with ant apply, chain ant CLI commands in scripts, operate on resources from Claude Code, and authenticate curl calls with CLI credentials.
---

This page covers task-oriented workflows built on the `ant` CLI. For the underlying flags and output options, see [Using the CLI](https://platform.claude.com/docs/en/cli-sdks-libraries/cli/using).

## Version-controlling API resources

To keep agents, environments, and other Claude Managed Agents resources as files in your repository, see [Manage resources as code with ant apply](https://platform.claude.com/docs/en/cli-sdks-libraries/cli/apply).

### Run the applied agent from the shell

Once an agent and environment exist, you can drive a session from the shell:

<Steps>
  <Step title="Start a session">
    Pass the agent and environment IDs to the session create command. After `ant apply`, read them from `claude-lock.json`. Each entry under `resources` takes its name from its file, such as `./agents/summarizer.md`, and has an `id`.

    ```bash
    ant beta:sessions create \
      --agent agent_011CYm1BLqPXpQRk5khsSXrs \
      --environment-id env_01595EKxaaTTGwwY3kyXdtbs \
      --title "Summarization task"
    ```

    ```json Output
    {
      "id": "session_01JZCh78XvmxJjiXVy3oSi7K",
      "status": "running"
      /* ... */
    }
    ```
  </Step>

  <Step title="Send a user message">
    Copy the session `id` from the previous output into `--session-id`:

    ```bash
    ant beta:sessions:events send \
      --session-id session_01JZCh78XvmxJjiXVy3oSi7K \
      --event '{type: user.message, content: [{type: text, text: "Summarize the benefits of type safety in one sentence."}]}'
    ```
  </Step>

  <Step title="Read the conversation">
    Once the agent has replied, list the session’s messages. Each `--type` names an event type to list. `--transform` picks the text of each message’s first block, and `--raw-output` prints it without quotes. `--format auto` overrides the interactive explorer that list commands open by default in a terminal:

    ```bash
    ant beta:sessions:events list \
      --session-id session_01JZCh78XvmxJjiXVy3oSi7K \
      --type user.message \
      --type agent.message \
      --transform 'content.0.text' \
      --raw-output \
      --format auto
    ```

    ```text Output wrap
    Summarize the benefits of type safety in one sentence.
    Type safety catches errors at compile time rather than runtime, reducing bugs, improving code clarity, enabling better tooling support, and making codebases easier to maintain and refactor with confidence.
    ```

    <Tip>
      To watch a session as it runs, use `ant beta:sessions:events stream --session-id session_01JZCh78XvmxJjiXVy3oSi7K --format jsonl`, which writes each event to stdout as it arrives.
    </Tip>
  </Step>
</Steps>

## Scripting patterns

The CLI is designed to compose with standard shell tooling.

### Chain list output into a second command

`--transform id --raw-output` on a list endpoint emits one bare ID on each line, so standard tools such as `head` and `xargs` apply directly. Capture the first result, then pass it to a follow-up command:

```bash
FIRST_AGENT=$(ant beta:agents list --transform id --raw-output | head -1)

ant beta:agents:versions list --agent-id "$FIRST_AGENT" --format jsonl
```

### Inspect errors

When the API returns an error, the CLI prints the method, URL, and response status, then the response body. All of it goes to stderr, and the command exits with code 1.

The `--transform-error` and `--format-error` flags work like `--transform` and `--format`, but on error responses. In this example, `--transform-error` cuts the response down to its `error.message` field, and `--raw-output` prints that field without quotes:

```bash
# No agent has this ID, so the API returns an error
ant beta:agents retrieve --agent-id agent_011CZZVDfwpymJkThABEftc3 \
  --transform-error error.message --raw-output
```

```text Output wrap
GET "https://api.anthropic.com/v1/agents/agent_011CZZVDfwpymJkThABEftc3": 404 Not Found
Agent not found.
```

If `--transform-error` matches nothing, the CLI prints the whole response body.

## Use the CLI from Claude Code

[Claude Code](https://code.claude.com/docs/en/overview) can run the `ant` CLI for you. With the CLI [installed and authenticated](https://platform.claude.com/docs/en/cli-sdks-libraries/cli/quickstart), you can ask Claude Code to operate on your API resources directly. For example:

* “List my recent agent sessions and summarize which ones errored.”
* “Upload every PDF in `./reports` to the Files API and print the resulting IDs.”
* “Pull the events for session `session_01...` and tell me where the agent got stuck.”

Claude Code runs `ant` commands, parses the structured output, and uses the results to complete your request (no custom integration code required).

## Authenticate curl requests with CLI credentials

To call the API with `curl` or another HTTP client, use your [`ant auth login`](https://platform.claude.com/docs/en/cli-sdks-libraries/cli/quickstart#authentication) credentials. The access token goes in the `Authorization` header as a bearer token, and `x-api-key` is only for [API keys](https://platform.claude.com/docs/en/manage-claude/api-keys). In CI, use [Workload Identity Federation](https://platform.claude.com/docs/en/manage-claude/workload-identity-federation).

`ant auth print-credentials --access-token` prints the active profile’s access token, refreshing it first if it is expired or near expiry:

```bash cURL
curl https://api.anthropic.com/v1/messages \
  -H "Authorization: Bearer $(ant auth print-credentials --access-token)" \
  -H "anthropic-version: 2026-10-21" \
  -H "content-type: application/json" \
  -d '{
    "model": "claude-opus-5-6",
    "max_tokens": 256,
    "messages": [{"role": "user", "content": "hi"}]
  }'
```

Run [`ant auth status`](https://platform.claude.com/docs/en/cli-sdks-libraries/cli/authentication#check-authentication-status) to confirm which organization and workspace you are logged in to; it warns when an environment variable is overriding your login. For the full ordering of credential sources, see [Credential precedence](https://platform.claude.com/docs/en/manage-claude/wif-reference#credential-precedence).