---
title: Connect to a Managed Agents session from your terminal
url: https://platform.claude.com/docs/en/cli-sdks-libraries/cli/sessions-connect
description: Attach the ant CLI to a Claude Managed Agents session to follow its transcript live, send messages, allow or deny tool calls, or open the session viewer in your browser.
---

`ant beta:sessions connect` attaches your terminal to an existing Claude Managed Agents [session](https://platform.claude.com/docs/en/managed-agents/sessions). It loads the session’s transcript and follows it live as the agent works. You can also step in: send a message, interrupt the agent, or allow or deny a tool call that is waiting for approval. With `--web`, it opens the session in the Claude Console’s session viewer in your browser instead.

The command requires version 1.32.0 or later of the CLI. To install or update the CLI and authenticate, see the [CLI quickstart](https://platform.claude.com/docs/en/cli-sdks-libraries/cli/quickstart).

## Connect to a session

Pass the ID of a session in your workspace. You can copy it from the create response, from `ant beta:sessions list`, or from the Console.

```bash CLI
ant beta:sessions connect sesn_011CZkZAtmR3yMPDzynEDxu7
```

Without `--web`, the command needs an interactive terminal. In scripts, use `ant beta:sessions:events stream` and `ant beta:sessions:events send` instead. See [CLI scripting and automation](https://platform.claude.com/docs/en/cli-sdks-libraries/cli/scripting).

Press Ctrl+C to detach. The session keeps running, and connecting again loads its full history.

## Follow and steer the session

The terminal view shows the conversation live: messages and tool calls, with each call’s duration and outcome. A status bar shows whether the session is running, idle, or waiting for your approval. In [multiagent](https://platform.claude.com/docs/en/managed-agents/multiagent-orchestration) sessions, the view follows the session’s primary thread, which includes the messages exchanged between the agent that the session runs and the agents it delegates to.

| Key | Action |
| ----- | ----- |
| Enter | Send your input as a `user.message` event. Alt+Enter or Ctrl+J starts a new line. |
| Esc | Interrupt the agent while it’s running (`user.interrupt`). |
| Ctrl+O | Show or hide detail: tool inputs and results, token usage, and status events. `--verbose` (`-v`) starts with detail shown. |
| Page Up, Page Down | Scroll through the transcript. Scrolling up pauses following; End resumes it. |
| Ctrl+C | Detach. Ctrl+D on an empty input line also detaches. |

When a tool call is waiting for your approval, the input line changes to **Allow tool call?** This occurs under an `always_ask` policy, or under `auto` when the server reaches no determination. Select **Yes**, **No**, or **No, and tell the agent why**. The CLI sends your choice as a [`user.tool_confirmation`](https://platform.claude.com/docs/en/managed-agents/permission-policies#respond-to-confirmation-requests) event, with any reason you type as its `deny_message`.

If the session is `terminated` or deleted, the view is read-only.

## Open the session viewer in your browser

```bash CLI
ant beta:sessions connect sesn_011CZkZAtmR3yMPDzynEDxu7 --web
```

`--web` serves the Console’s session viewer from a local server on `127.0.0.1`, prints its URL, and opens it in your browser. Add `--no-browser` to skip opening the browser. You can also send messages, interrupt the agent, and allow or deny a tool call from the browser. Unlike the terminal view, the browser viewer follows every thread of a multiagent session.

The URL can be opened once, within 2 minutes of being printed. Reloading that tab works, but to open the viewer anywhere else, run the command again. Your credentials never leave the CLI: the page sends requests only to the local `ant` process, which makes the API requests. The server runs until you press Ctrl+C.

If the viewer doesn’t open or a browser tab displays an error, follow these steps in order on the machine that runs the CLI:

1. Paste the URL from your terminal into a browser’s address bar within 2 minutes of the CLI printing the URL. If that machine has no browser, skip to step 3: the local server accepts no connections from other machines.
2. If the viewer still doesn’t open or those 2 minutes have passed, press Ctrl+C, run the command again with `--no-browser`, and paste the new URL.
3. If the new URL fails too, press Ctrl+C, run the command without `--web`, and use the terminal view.

The [latest version of `ant`](https://platform.claude.com/docs/en/cli-sdks-libraries/cli/quickstart#installation) opens the viewer through a file in your system’s temporary directory, and the file redirects the browser to the URL. A browser that can’t access that directory displays an error such as “File not found” or `ERR_FILE_NOT_FOUND` instead of the viewer. That failed attempt doesn’t count as opening the URL, so step 1 still works.