---
title: Manage resources as code with ant apply
url: https://platform.claude.com/docs/en/cli-sdks-libraries/cli/apply
description: Declare agents, environments, skills, memory stores, deployments, and vaults as files in your repository and keep the API's resources in sync with them using ant apply.
---

`ant apply` creates and updates Claude API resources from files: agents, environments, skills, memory stores, deployments, and vaults. They live in your repository and change through the same review as your code. You describe each resource in a file, run `ant apply`, and approve the plan it shows. Then you commit the `claude-lock.json` it writes, so the next run updates the same resources instead of creating new ones.

To install and authenticate the CLI, see the [CLI quickstart](https://platform.claude.com/docs/en/cli-sdks-libraries/cli/quickstart). `ant apply` requires CLI version 1.30.0 or later.

## Apply your first agent

Write the agent as a Markdown file under `agents/` and apply it:

<CodeGroup>
  <CodeGroupItem>
    ```bash CLI
    ant apply agents/summarizer.md
    ```

    <File filename="agents/summarizer.md">
      ```markdown
      ---
      name: Summarizer
      model: claude-opus-5-6
      ---

      You are a helpful assistant that writes concise summaries.
      ```
    </File>
  </CodeGroupItem>
</CodeGroup>

The frontmatter holds the agent’s configuration (the fields from [Define your agent](https://platform.claude.com/docs/en/managed-agents/agent-setup)) and the body is its system prompt. `ant apply` [infers](https://platform.claude.com/docs/en/cli-sdks-libraries/cli/apply#kind-inference) that the file is an agent from its path, here the `agents/` directory.

In an interactive terminal, `ant apply` prints the plan and waits for your approval:

```text Output wrap
First apply  ./claude-lock.json does not exist yet and will be created

Resources will be created with
  credentials   API key (ANTHROPIC_API_KEY)
  host          api.anthropic.com
  organization  1b0c2a4d-6c1f-4f0e-9a57-2e8d1c3b4a5f
  workspace     wrkspc_01JwQvzr7rXLA5AGx3HKfFUJ

Preview  ./claude-lock.json (new)

± Name                    Plan
+ ./agents/summarizer.md  create

Resources  + 1 to create

Apply these changes? (y)es / (n)o / (d)etails y

Apply  ./claude-lock.json

± Name                    Status
+ ./agents/summarizer.md  created    agent_011CYm1BLqPXpQRk5khsSXrs

Resources  + 1 created

State written to ./claude-lock.json
```

Answer `d` to see details first: the fields of each new resource, or a field-by-field diff of each update. `--dry-run` prints that detailed plan and exits without changing anything.

To change the agent, edit the file and run `ant apply` again. The plan then shows an update instead of a create.

## Commit claude-lock.json

The first `ant apply` writes `claude-lock.json`, the lockfile, in the directory you run it from, so run it from the repository root. It records the ID of the resource each file created and the organization and workspace the resources live in:

```json claude-lock.json
{
  "version": 1,
  "origin": {
    "base_url": "https://api.anthropic.com",
    "organization_id": "1b0c2a4d-6c1f-4f0e-9a57-2e8d1c3b4a5f",
    "workspace_id": "wrkspc_01JwQvzr7rXLA5AGx3HKfFUJ"
  },
  "resources": {
    "./agents/summarizer.md": {
      "kind": "agent",
      "id": "agent_011CYm1BLqPXpQRk5khsSXrs",
      "version": "1",
      "hash": "d23251c8d99b3613a64f3f8d87f5fad4",
      "stamp": "1"
    }
  }
}
```

Commit it with your files. It’s how the next run, on your machine or in CI, finds these resources instead of creating them again, and it’s where you read an agent’s ID to [start a session](https://platform.claude.com/docs/en/managed-agents/sessions).

The `hash` field fingerprints what `ant apply` last sent, so a later run can detect an edited file. To detect an edit made outside these files, the command compares an agent’s or skill’s recorded version with the current one. For any other resource, it compares the `updated_at` timestamp recorded in `stamp`.

## Grow it into a project

You can declaratively define the other resources as files as well. A file holds the request body you would send to that kind’s create endpoint:

* An [environment](https://platform.claude.com/docs/en/managed-agents/environments) is a YAML file in `environments/`.
* A [memory store](https://platform.claude.com/docs/en/managed-agents/memory) is a YAML file in `memory_stores/`.
* A [deployment](https://platform.claude.com/docs/en/managed-agents/scheduled-deployments) is a Markdown file in `deployments/`: the frontmatter is the request body and the prose becomes the message that starts each session.
* A [skill](https://platform.claude.com/docs/en/managed-agents/skills) is a directory with a `SKILL.md` at its root, conventionally under `skills/`, uploaded as one bundle.
* A [vault](https://platform.claude.com/docs/en/managed-agents/vaults) is a YAML file in `vaults/` whose only fields are `display_name` and, optionally, `metadata`. Vault files need CLI version 1.34.0 or later.

Any resource except a skill can be written as YAML, JSON, or Markdown. In Markdown, the frontmatter is the body and the prose fills the kind’s text field: an agent’s `system`, an environment’s or memory store’s `description`, a deployment’s first message. A vault has no text field, so `ant apply` refuses a vault Markdown file that has prose.

Resources refer to each other by path. Wherever the API expects another resource’s ID, write the relative path to that resource’s file instead. In this project, the reviewer agent lists `../skills/pr-summary` under `skills`, the agent in `agents/lead.md` lists `./reviewer.md` under `multiagent.subagents.predefined_agents`, and the deployment names its agent, environment, and memory store by path. `ant apply` creates them in dependency order and fills in the real IDs. A path under `multiagent.subagents.predefined_agents` or `multiagent.workflows.predefined_agents` needs CLI version 1.40.0 or later. The project has six files:

<FileExplorer>
  <File filename="agents/reviewer.md">
    ```markdown
    ---
    name: Code reviewer
    model: claude-opus-5-6
    tools:
      - type: agent_toolset_20260401
        configs:
          - name: web_search
            enabled: false
          - name: web_fetch
            enabled: false
    skills:
      - ../skills/pr-summary
    ---

    You review pull requests for correctness, security, and readability.
    ```
  </File>

  <File filename="agents/lead.md">
    ```markdown
    ---
    name: Engineering lead
    model: claude-opus-5-6
    multiagent:
      type: multiagent_20261001
      subagents:
        type: enabled
        predefined_agents:
          - ./reviewer.md
    ---

    You coordinate engineering work. Delegate code review to the reviewer.
    ```
  </File>

  <File filename="skills/pr-summary/SKILL.md">
    ```markdown
    ---
    name: pr-summary
    description: Summarize a pull request's changes and risks in the team's review format.
    ---

    # PR summary

    List what changed, why, and anything a reviewer should look at closely, in three short sections.
    ```
  </File>

  <File filename="environments/cloud.yaml">
    ```yaml
    # yaml-language-server: $schema=https://platform.claude.com/schemas/ant/beta/environment.json
    name: review-env
    description: Cloud container with limited networking for review sessions.
    config:
      type: cloud
      networking:
        type: limited
        allow_package_managers: true
    ```
  </File>

  <File filename="memory_stores/review-notes.yaml">
    ```yaml
    # yaml-language-server: $schema=https://platform.claude.com/schemas/ant/beta/memory_store.json
    name: Review notes
    description: Recurring issues and house-style decisions the reviewer has recorded between runs.
    ```
  </File>

  <File filename="deployments/nightly.md">
    ```markdown
    ---
    name: Nightly review
    agent: ../agents/reviewer.md # the API's agent field: sent as {type: agent, id, version}
    environment_id: ../environments/cloud.yaml # sent as the environment's ID
    resources:
      - path: ../memory_stores/review-notes.yaml
        access: read_write
    schedule:
      type: cron
      expression: "0 3 * * *"
      timezone: America/Los_Angeles
    ---

    Review any open pull requests. Start with the oldest.
    ```
  </File>
</FileExplorer>

Apply the whole directory:

```bash CLI
ant apply .
```

`claude-lock.json` then has an entry for every file in the project.

Relative paths are how these files point at each other. `ant apply` pins agent and skill references to the version it just applied, so editing `reviewer.md` or the skill updates everything that references them in the same run. A path also works inside an object, as in the deployment’s `resources` entry, where the other keys such as `access` are kept.

To point at a resource these files don’t manage, write its ID (`agent_...`, `skill_...`) instead. Anything else, such as `{type: anthropic, skill_id: xlsx}`, is sent to the API as written. A skill reference can also be a GitHub URL of the form `https://github.com/<owner>/<repo>/tree/<branch>/<dir>`, for example a directory of Anthropic’s open-source [skills repository](https://github.com/anthropics/skills): `ant apply` downloads and uploads that directory, pinned to the resolved commit until you run with `--upgrade` (set `GITHUB_TOKEN` for a private repository).

A path can also be a glob. Under `skills`, a glob references every skill it matches and skips anything else it matches, such as a README. Under an agent’s `tools`, a path or glob names YAML or JSON files instead of resources: `ant apply` inserts each file’s contents, one tool or a list of tools, into the list at that position. Put those files in a subdirectory such as `agents/tools/`, because `ant apply` refuses to insert a file that it would also read as an agent. A path or glob that matches nothing is an error.

```markdown agents/reviewer.md
---
name: Code reviewer
model: claude-opus-5-6
tools:
  - type: agent_toolset_20260401
    configs:
      - name: web_search
        enabled: false
      - name: web_fetch
        enabled: false
  - ./tools/*.json # the tools in these files are inserted here
skills:
  - ../skills/* # every skill under skills/
---

You review pull requests for correctness, security, and readability.
```

```json agents/tools/get_ci_status.json
{
  "type": "custom",
  "name": "get_ci_status",
  "description": "Get the CI status of a pull request",
  "input_schema": {
    "type": "object",
    "properties": {
      "pull_request": {
        "type": "integer",
        "description": "Pull request number"
      }
    },
    "required": ["pull_request"]
  }
}
```

### How ant apply infers a file’s kind

When `ant apply` walks a directory, it determines each file’s kind from the first of these that matches:

1. A top-level `type` field in the file.
2. The directory the file is directly in: `agents/`, `environments/`, `memory_stores/`, `deployments/`, or `vaults/`.
3. A file name that starts with the kind, such as `environment_staging.md`.
   * Vaults are the exception: `ant apply` does not take the kind from a name such as `vault_staging.yaml`, because other tools name their secrets files `vault.yml`. Keep a vault file in `vaults/` or give it `type: vault`.

It skips files that match none of these, such as READMEs and CI configuration, unless you name them on the command line. A named Markdown file that matches none is treated as an agent, and a named YAML or JSON file that matches none is an error.

## Edit and reapply

Running `ant apply` with no arguments reconciles every file the lockfile tracks. At a terminal, it also lists untracked resource files under the lockfile’s directory and offers to add them. Deleting a field from a file clears it on the resource if the API allows that field to be cleared. A field you never set, or one the API can’t clear, keeps its current value.

If a resource was edited, archived, or deleted outside these files (in the Claude Console, for example), the plan ends with `This plan cannot be applied:` and the reason. The command then exits with `refusing to apply`. Pass `--force` to overwrite the edit or create a replacement.

[Pausing or unpausing a deployment](https://platform.claude.com/docs/en/managed-agents/scheduled-deployments#managing-deployment-lifecycle) counts as an edit outside these files. This includes an [automatic pause after a failed run](https://platform.claude.com/docs/en/managed-agents/scheduled-deployments#failure-behavior). Before you pass `--force` to clear the refusal, check that nobody made other changes, because the flag overwrites those too. It doesn’t unpause the deployment.

`ant apply` can also refuse a deployment that nobody edited, because some older versions read the `async_tools` field in the deployment response as an edit. To avoid this, update to CLI version 2.18.0 or later. From that version on, the command refuses a deployment that was paused or unpaused since its last apply, even if the server paused it after a failed run. Each time, check that nobody made other changes to your resources, and then pass `--force` for that apply only.

Deleting a file leaves its resource in place with a warning, and `--prune` removes it (archiving it, or deleting it for a skill). Renaming a file therefore declares a new resource and leaves the old one in place until you prune.

`ant apply` can’t adopt a resource you created in the Console or with `ant beta:agents create`. Only what’s in the lockfile is managed, and applying a file that describes an existing agent creates a second one. If you downloaded your agent from the Console with **Export as code**, the download includes its own `claude-lock.json`, so applying it updates the resources you built there.

## Run ant apply in CI

Without a terminal, `ant apply` prints the plan and stops with `cannot ask for confirmation without a terminal; re-run with --yes to apply, or --dry-run to see the plan only`. Set up CI as follows:

* Run `ant apply --yes .` on your default branch after merge, naming the project directory. A bare `ant apply --yes` reconciles only files the lockfile already tracks and skips a newly added one.
* On pull requests, run `ant apply --dry-run .` to print the plan for reviewers. It’s informational only and exits 0 even when the plan is blocked.
* Commit the updated `claude-lock.json` to your default branch at the end of the job, even when the apply step failed partway, because a partial apply still records what it created.
* Run one apply at a time. `ant apply` stops a second run only when the same user runs both on the same machine with the same lockfile.
* Authenticate with [Workload Identity Federation](https://platform.claude.com/docs/en/manage-claude/workload-identity-federation) rather than a stored API key, as an identity that reaches the organization and workspace recorded in `claude-lock.json`. `ant apply` refuses credentials that resolve to any other organization or workspace.

If a run’s lockfile never reaches your default branch, the next run creates the new resources again, scheduled deployments included. If the first run also updated a resource, the next run refuses to apply instead. This happens on GitHub if your rules block direct pushes to that branch. To let the workflow push, [add a GitHub App to your ruleset’s bypass list](https://docs.github.com/en/repositories/configuring-branches-and-merges-in-your-repository/managing-rulesets/creating-rulesets-for-a-repository#granting-bypass-permissions-for-your-branch-or-tag-ruleset) and set `token` in the workflow’s `actions/checkout` step to the app’s [installation token](https://docs.github.com/en/apps/creating-github-apps/authenticating-with-a-github-app/making-authenticated-api-requests-with-a-github-app-in-a-github-actions-workflow).

This GitHub Actions workflow does everything on the list except the pull request plan. It applies on every push to `main`:

```yaml .github/workflows/ant-apply.yml
name: ant apply
on:
  push:
    branches: [main]
    paths-ignore: [claude-lock.json] # so the lockfile commit doesn't start this workflow again

jobs:
  apply:
    runs-on: ubuntu-latest
    environment: agents-prod # protect it in GitHub: required reviewers, main only
    concurrency: ant-apply # one apply at a time
    permissions:
      id-token: write # to request the identity token
      contents: write # to push the lockfile commit
    env:
      ANTHROPIC_FEDERATION_RULE_ID: fdrl_...
      ANTHROPIC_ORGANIZATION_ID: 00000000-0000-0000-0000-000000000000
      ANTHROPIC_SERVICE_ACCOUNT_ID: svac_...
      ANTHROPIC_IDENTITY_TOKEN_FILE: /tmp/gha-jwt
    steps:
      - uses: actions/checkout@v5
        with:
          ref: main # the tip of main, so a queued run has the previous run's lockfile commit
      - name: Install the ant CLI
        run: |
          VERSION=2.24.0
          curl -fsSL "https://github.com/anthropics/anthropic-cli/releases/download/v${VERSION}/ant_${VERSION}_linux_amd64.tar.gz" \
            | sudo tar -xz -C /usr/local/bin ant
      - name: Fetch GitHub OIDC token
        run: |
          curl -fsS -H "Authorization: Bearer $ACTIONS_ID_TOKEN_REQUEST_TOKEN" \
            "$ACTIONS_ID_TOKEN_REQUEST_URL&audience=https://api.anthropic.com" \
            | jq -r .value > "$ANTHROPIC_IDENTITY_TOKEN_FILE"
      - name: Apply
        run: ant apply --yes .
      - name: Commit the lockfile
        if: always() # a partial apply still records what it created
        run: |
          git diff --quiet claude-lock.json && exit 0 # nothing changed
          git config user.name "github-actions[bot]"
          git config user.email "github-actions[bot]@users.noreply.github.com"
          git commit -am "Update claude-lock.json [skip ci]"
          git pull --rebase # main can move during the apply, and a plain push would then be rejected
          git push
```

Run the first `ant apply` on your machine and commit `claude-lock.json` before you turn the workflow on. The last step commits changes only to a lockfile that Git already tracks.

To create the federation rule and service account that the `env` block names, see [Use WIF with GitHub Actions](https://platform.claude.com/docs/en/manage-claude/wif-providers/github-actions). Enable the rule for a single workspace, the one recorded in `claude-lock.json`, so that the token exchange doesn’t need a workspace ID. Because the job names an environment, its identity token’s `sub` claim is `repo:<owner>/<repo>:environment:agents-prod`, so that’s the value the rule’s `subject_prefix` must match.

## Flags

| Flag | Effect |
| ----- | ----- |
| `--dry-run` | Print the plan and exit without applying or writing the lockfile. Exits 0 even when the plan is blocked. |
| `--yes` | Apply without asking for confirmation. Required when there’s no terminal. |
| `--force` | Apply even where a resource was changed, archived, or deleted outside these files. |
| `--prune` | Remove resources that are in the lockfile but no longer declared in a file. |
| `--upgrade` | Re-resolve skills referenced by GitHub URL, which otherwise stay pinned to the commit recorded in the lockfile. |
| `--lock-file <path>` | Use this lockfile instead of searching upward from the current directory. Keep one for each organization or workspace: `ant apply` refuses a lockfile whose organization or workspace doesn’t match your credentials. |
| `--verbose`, `-v` | Show unchanged resources and full field values in the plan. |

## Next steps

<CardGroup cols={3}>
  <Card title="Start a session" icon="terminal" href="https://platform.claude.com/docs/en/managed-agents/sessions">
    Run the agents you applied, from the CLI or an SDK
  </Card>

  <Card title="Scheduled deployments" icon="clock" href="https://platform.claude.com/docs/en/managed-agents/scheduled-deployments">
    Deployment fields, run history, and pausing
  </Card>

  <Card title="CLI scripting and automation" icon="code" href="https://platform.claude.com/docs/en/cli-sdks-libraries/cli/scripting">
    Scripting patterns and use from Claude Code
  </Card>
</CardGroup>